> **Note:** This repository contains Anthropic's implementation of skills for Claude. For information about the Agent Skills standard, see [agentskills.io](http://agentskills.io).

[![skills.sh](https://skills.sh/b/anthropics/skills)](https://skills.sh/anthropics/skills)

# Skills
Skills are folders of instructions, scripts, and resources that Claude loads dynamically to improve performance on specialized tasks. Skills teach Claude how to complete specific tasks in a repeatable way, whether that's creating documents with your company's brand guidelines, analyzing data using your organization's specific workflows, or automating personal tasks.

For more information, check out:
- [What are skills?](https://support.claude.com/en/articles/12512176-what-are-skills)
- [Using skills in Claude](https://support.claude.com/en/articles/12512180-using-skills-in-claude)
- [How to create custom skills](https://support.claude.com/en/articles/12512198-creating-custom-skills)
- [Equipping agents for the real world with Agent Skills](https://anthropic.com/engineering/equipping-agents-for-the-real-world-with-agent-skills)

# About This Repository

This repository contains skills that demonstrate what's possible with Claude's skills system. These skills range from creative applications (art, music, design) to technical tasks (testing web apps, MCP server generation) to enterprise workflows (communications, branding, etc.).

Each skill is self-contained in its own folder with a `SKILL.md` file containing the instructions and metadata that Claude uses. Browse through these skills to get inspiration for your own skills or to understand different patterns and approaches.

Many skills in this repo are open source (Apache 2.0). We've also included the document creation & editing skills that power [Claude's document capabilities](https://www.anthropic.com/news/create-files) under the hood in the [`skills/docx`](./skills/docx), [`skills/pdf`](./skills/pdf), [`skills/pptx`](./skills/pptx), and [`skills/xlsx`](./skills/xlsx) subfolders. These are also open source (Apache 2.0), and we wanted to share them with developers as a reference for more complex skills that are actively used in a production AI application.

## Disclaimer

**These skills are provided for demonstration and educational purposes only.** While some of these capabilities may be available in Claude, the implementations and behaviors you receive from Claude may differ from what is shown in these skills. These skills are meant to illustrate patterns and possibilities. Always test skills thoroughly in your own environment before relying on them for critical tasks.

# Skill Sets
- [./skills](./skills): Skill examples for Creative & Design, Development & Technical, Enterprise & Communication, and Document Skills
- [./spec](./spec): The Agent Skills specification
- [./template](./template): Skill template

# Try in Claude Code, Claude.ai, and the API

## Claude Code
You can register this repository as a Claude Code Plugin marketplace by running the following command in Claude Code:
```
/plugin marketplace add anthropics/skills
```

Then, to install a specific set of skills:
1. Select `Browse and install plugins`
2. Select `anthropic-agent-skills`
3. Select `document-skills` or `example-skills`
4. Select `Install now`

Alternatively, directly install either Plugin via:
```
/plugin install document-skills@anthropic-agent-skills
/plugin install example-skills@anthropic-agent-skills
```

After installing the plugin, you can use the skill by just mentioning it. For instance, if you install the `document-skills` plugin from the marketplace, you can ask Claude Code to do something like: "Use the PDF skill to extract the form fields from `path/to/some-file.pdf`"

## Claude.ai

These example skills are all already available to paid plans in Claude.ai. 

To use any skill from this repository or upload custom skills, follow the instructions in [Using skills in Claude](https://support.claude.com/en/articles/12512180-using-skills-in-claude#h_a4222fa77b).

## Claude API

You can use Anthropic's pre-built skills, and upload custom skills, via the Claude API. See the [Skills API Quickstart](https://docs.claude.com/en/api/skills-guide#creating-a-skill) for more.

# Creating a Basic Skill

Skills are simple to create - just a folder with a `SKILL.md` file containing YAML frontmatter and instructions. You can use the **template-skill** in this repository as a starting point:

```markdown
---
name: my-skill-name
description: A clear description of what this skill does and when to use it
---

# My Skill Name

[Add your instructions here that Claude will follow when this skill is active]

## Examples
- Example usage 1
- Example usage 2

## Guidelines
- Guideline 1
- Guideline 2
```

The frontmatter requires only two fields:
- `name` - A unique identifier for your skill (lowercase, hyphens for spaces)
- `description` - A complete description of what the skill does and when to use it

The markdown content below contains the instructions, examples, and guidelines that Claude will follow. For more details, see [How to create custom skills](https://support.claude.com/en/articles/12512198-creating-custom-skills).

# Partner Skills

Skills are a great way to teach Claude how to get better at using specific pieces of software. As we see awesome example skills from partners, we may highlight some of them here:

- **Notion** - [Notion Skills for Claude](https://www.notion.so/notiondevs/Notion-Skills-for-Claude-28da4445d27180c7af1df7d8615723d0)
