# **Third-Party Notices**

THE FOLLOWING SETS FORTH ATTRIBUTION NOTICES FOR THIRD PARTY SOFTWARE THAT MAY BE CONTAINED IN PORTIONS OF THIS PRODUCT.

---

## **BSD 2-Clause License**

The following components are licensed under BSD 2-Clause License reproduced below:

**imageio 2.37.0**, Copyright (c) 2014-2022, imageio developers

**imageio-ffmpeg 0.6.0**, Copyright (c) 2019-2025, imageio 

**License Text:**

Redistribution and use in source and binary forms, with or without modification, are permitted provided that the following conditions are met:

1. Redistributions of source code must retain the above copyright notice, this list of conditions and the following disclaimer.  
     
2. Redistributions in binary form must reproduce the above copyright notice, this list of conditions and the following disclaimer in the documentation and/or other materials provided with the distribution.

THIS SOFTWARE IS PROVIDED BY THE COPYRIGHT HOLDERS AND CONTRIBUTORS "AS IS" AND ANY EXPRESS OR IMPLIED WARRANTIES, INCLUDING, BUT NOT LIMITED TO, THE IMPLIED WARRANTIES OF MERCHANTABILITY AND FITNESS FOR A PARTICULAR PURPOSE ARE DISCLAIMED. IN NO EVENT SHALL THE COPYRIGHT HOLDER OR CONTRIBUTORS BE LIABLE FOR ANY DIRECT, INDIRECT, INCIDENTAL, SPECIAL, EXEMPLARY, OR CONSEQUENTIAL DAMAGES (INCLUDING, BUT NOT LIMITED TO, PROCUREMENT OF SUBSTITUTE GOODS OR SERVICES; LOSS OF USE, DATA, OR PROFITS; OR BUSINESS INTERRUPTION) HOWEVER CAUSED AND ON ANY THEORY OF LIABILITY, WHETHER IN CONTRACT, STRICT LIABILITY, OR TORT (INCLUDING NEGLIGENCE OR OTHERWISE) ARISING IN ANY WAY OUT OF THE USE OF THIS SOFTWARE, EVEN IF ADVISED OF THE POSSIBILITY OF SUCH DAMAGE.

---

## **GNU General Public License v3.0**

The following components are licensed under GNU General Public License v3.0 reproduced below:

**FFmpeg 7.0.2**, Copyright (c) 2000-2024 the FFmpeg developers

Source Code: [https://ffmpeg.org/releases/ffmpeg-7.0.2.tar.xz](https://ffmpeg.org/releases/ffmpeg-7.0.2.tar.xz)

**License Text:**

GNU GENERAL PUBLIC LICENSE Version 3, 29 June 2007

Copyright © 2007 Free Software Foundation, Inc. [https://fsf.org/](https://fsf.org/)

Everyone is permitted to copy and distribute verbatim copies of this license document, but changing it is not allowed.

Preamble

The GNU General Public License is a free, copyleft license for software and other kinds of works.

The licenses for most software and other practical works are designed to take away your freedom to share and change the works. By contrast, the GNU General Public License is intended to guarantee your freedom to share and change all versions of a program--to make sure it remains free software for all its users. We, the Free Software Foundation, use the GNU General Public License for most of our software; it applies also to any other work released this way by its authors. You can apply it to your programs, too.

When we speak of free software, we are referring to freedom, not price. Our General Public Licenses are designed to make sure that you have the freedom to distribute copies of free software (and charge for them if you wish), that you receive source code or can get it if you want it, that you can change the software or use pieces of it in new free programs, and that you know you can do these things.

To protect your rights, we need to prevent others from denying you these rights or asking you to surrender the rights. Therefore, you have certain responsibilities if you distribute copies of the software, or if you modify it: responsibilities to respect the freedom of others.

For example, if you distribute copies of such a program, whether gratis or for a fee, you must pass on to the recipients the same freedoms that you received. You must make sure that they, too, receive or can get the source code. And you must show them these terms so they know their rights.

Developers that use the GNU GPL protect your rights with two steps: (1) assert copyright on the software, and (2) offer you this License giving you legal permission to copy, distribute and/or modify it.

For the developers' and authors' protection, the GPL clearly explains that there is no warranty for this free software. For both users' and authors' sake, the GPL requires that modified versions be marked as changed, so that their problems will not be attributed erroneously to authors of previous versions.

Some devices are designed to deny users access to install or run modified versions of the software inside them, although the manufacturer can do so. This is fundamentally incompatible with the aim of protecting users' freedom to change the software. The systematic pattern of such abuse occurs in the area of products for individuals to use, which is precisely where it is most unacceptable. Therefore, we have designed this version of the GPL to prohibit the practice for those products. If such problems arise substantially in other domains, we stand ready to extend this provision to those domains in future versions of the GPL, as needed to protect the freedom of users.

Finally, every program is threatened constantly by software patents. States should not allow patents to restrict development and use of software on general-purpose computers, but in those that do, we wish to avoid the special danger that patents applied to a free program could make it effectively proprietary. To prevent this, the GPL assures that patents cannot be used to render the program non-free.

The precise terms and conditions for copying, distribution and modification follow.

TERMS AND CONDITIONS

0. Definitions.

"This License" refers to version 3 of the GNU General Public License.

"Copyright" also means copyright-like laws that apply to other kinds of works, such as semiconductor masks.

"The Program" refers to any copyrightable work licensed under this License. Each licensee is addressed as "you". "Licensees" and "recipients" may be individuals or organizations.

To "modify" a work means to copy from or adapt all or part of the work in a fashion requiring copyright permission, other than the making of an exact copy. The resulting work is called a "modified version" of the earlier work or a work "based on" the earlier work.

A "covered work" means either the unmodified Program or a work based on the Program.

To "propagate" a work means to do anything with it that, without permission, would make you directly or secondarily liable for infringement under applicable copyright law, except executing it on a computer or modifying a private copy. Propagation includes copying, distribution (with or without modification), making available to the public, and in some countries other activities as well.

To "convey" a work means any kind of propagation that enables other parties to make or receive copies. Mere interaction with a user through a computer network, with no transfer of a copy, is not conveying.

An interactive user interface displays "Appropriate Legal Notices" to the extent that it includes a convenient and prominently visible feature that (1) displays an appropriate copyright notice, and (2) tells the user that there is no warranty for the work (except to the extent that warranties are provided), that licensees may convey the work under this License, and how to view a copy of this License. If the interface presents a list of user commands or options, such as a menu, a prominent item in the list meets this criterion.

1. Source Code.

The "source code" for a work means the preferred form of the work for making modifications to it. "Object code" means any non-source form of a work.

A "Standard Interface" means an interface that either is an official standard defined by a recognized standards body, or, in the case of interfaces specified for a particular programming language, one that is widely used among developers working in that language.

The "System Libraries" of an executable work include anything, other than the work as a whole, that (a) is included in the normal form of packaging a Major Component, but which is not part of that Major Component, and (b) serves only to enable use of the work with that Major Component, or to implement a Standard Interface for which an implementation is available to the public in source code form. A "Major Component", in this context, means a major essential component (kernel, window system, and so on) of the specific operating system (if any) on which the executable work runs, or a compiler used to produce the work, or an object code interpreter used to run it.

The "Corresponding Source" for a work in object code form means all the source code needed to generate, install, and (for an executable work) run the object code and to modify the work, including scripts to control those activities. However, it does not include the work's System Libraries, or general-purpose tools or generally available free programs which are used unmodified in performing those activities but which are not part of the work. For example, Corresponding Source includes interface definition files associated with source files for the work, and the source code for shared libraries and dynamically linked subprograms that the work is specifically designed to require, such as by intimate data communication or control flow between those subprograms and other parts of the work.

The Corresponding Source need not include anything that users can regenerate automatically from other parts of the Corresponding Source.

The Corresponding Source for a work in source code form is that same work.

2. Basic Permissions.

All rights granted under this License are granted for the term of copyright on the Program, and are irrevocable provided the stated conditions are met. This License explicitly affirms your unlimited permission to run the unmodified Program. The output from running a covered work is covered by this License only if the output, given its content, constitutes a covered work. This License acknowledges your rights of fair use or other equivalent, as provided by copyright law.

You may make, run and propagate covered works that you do not convey, without conditions so long as your license otherwise remains in force. You may convey covered works to others for the sole purpose of having them make modifications exclusively for you, or provide you with facilities for running those works, provided that you comply with the terms of this License in conveying all material for which you do not control copyright. Those thus making or running the covered works for you must do so exclusively on your behalf, under your direction and control, on terms that prohibit them from making any copies of your copyrighted material outside their relationship with you.

Conveying under any other circumstances is permitted solely under the conditions stated below. Sublicensing is not allowed; section 10 makes it unnecessary.

3. Protecting Users' Legal Rights From Anti-Circumvention Law.

No covered work shall be deemed part of an effective technological measure under any applicable law fulfilling obligations under article 11 of the WIPO copyright treaty adopted on 20 December 1996, or similar laws prohibiting or restricting circumvention of such measures.

When you convey a covered work, you waive any legal power to forbid circumvention of technological measures to the extent such circumvention is effected by exercising rights under this License with respect to the covered work, and you disclaim any intention to limit operation or modification of the work as a means of enforcing, against the work's users, your or third parties' legal rights to forbid circumvention of technological measures.

4. Conveying Verbatim Copies.

You may convey verbatim copies of the Program's source code as you receive it, in any medium, provided that you conspicuously and appropriately publish on each copy an appropriate copyright notice; keep intact all notices stating that this License and any non-permissive terms added in accord with section 7 apply to the code; keep intact all notices of the absence of any warranty; and give all recipients a copy of this License along with the Program.

You may charge any price or no price for each copy that you convey, and you may offer support or warranty protection for a fee.

5. Conveying Modified Source Versions.

You may convey a work based on the Program, or the modifications to produce it from the Program, in the form of source code under the terms of section 4, provided that you also meet all of these conditions:

a) The work must carry prominent notices stating that you modified it, and giving a relevant date.

b) The work must carry prominent notices stating that it is released under this License and any conditions added under section 7\. This requirement modifies the requirement in section 4 to "keep intact all notices".

c) You must license the entire work, as a whole, under this License to anyone who comes into possession of a copy. This License will therefore apply, along with any applicable section 7 additional terms, to the whole of the work, and all its parts, regardless of how they are packaged. This License gives no permission to license the work in any other way, but it does not invalidate such permission if you have separately received it.

d) If the work has interactive user interfaces, each must display Appropriate Legal Notices; however, if the Program has interactive interfaces that do not display Appropriate Legal Notices, your work need not make them do so.

A compilation of a covered work with other separate and independent works, which are not by their nature extensions of the covered work, and which are not combined with it such as to form a larger program, in or on a volume of a storage or distribution medium, is called an "aggregate" if the compilation and its resulting copyright are not used to limit the access or legal rights of the compilation's users beyond what the individual works permit. Inclusion of a covered work in an aggregate does not cause this License to apply to the other parts of the aggregate.

6. Conveying Non-Source Forms.

You may convey a covered work in object code form under the terms of sections 4 and 5, provided that you also convey the machine-readable Corresponding Source under the terms of this License, in one of these ways:

a) Convey the object code in, or embodied in, a physical product (including a physical distribution medium), accompanied by the Corresponding Source fixed on a durable physical medium customarily used for software interchange.

b) Convey the object code in, or embodied in, a physical product (including a physical distribution medium), accompanied by a written offer, valid for at least three years and valid for as long as you offer spare parts or customer support for that product model, to give anyone who possesses the object code either (1) a copy of the Corresponding Source for all the software in the product that is covered by this License, on a durable physical medium customarily used for software interchange, for a price no more than your reasonable cost of physically performing this conveying of source, or (2) access to copy the Corresponding Source from a network server at no charge.

c) Convey individual copies of the object code with a copy of the written offer to provide the Corresponding Source. This alternative is allowed only occasionally and noncommercially, and only if you received the object code with such an offer, in accord with subsection 6b.

d) Convey the object code by offering access from a designated place (gratis or for a charge), and offer equivalent access to the Corresponding Source in the same way through the same place at no further charge. You need not require recipients to copy the Corresponding Source along with the object code. If the place to copy the object code is a network server, the Corresponding Source may be on a different server (operated by you or a third party) that supports equivalent copying facilities, provided you maintain clear directions next to the object code saying where to find the Corresponding Source. Regardless of what server hosts the Corresponding Source, you remain obligated to ensure that it is available for as long as needed to satisfy these requirements.

e) Convey the object code using peer-to-peer transmission, provided you inform other peers where the object code and Corresponding Source of the work are being offered to the general public at no charge under subsection 6d.

A separable portion of the object code, whose source code is excluded from the Corresponding Source as a System Library, need not be included in conveying the object code work.

A "User Product" is either (1) a "consumer product", which means any tangible personal property which is normally used for personal, family, or household purposes, or (2) anything designed or sold for incorporation into a dwelling. In determining whether a product is a consumer product, doubtful cases shall be resolved in favor of coverage. For a particular product received by a particular user, "normally used" refers to a typical or common use of that class of product, regardless of the status of the particular user or of the way in which the particular user actually uses, or expects or is expected to use, the product. A product is a consumer product regardless of whether the product has substantial commercial, industrial or non-consumer uses, unless such uses represent the only significant mode of use of the product.

"Installation Information" for a User Product means any methods, procedures, authorization keys, or other information required to install and execute modified versions of a covered work in that User Product from a modified version of its Corresponding Source. The information must suffice to ensure that the continued functioning of the modified object code is in no case prevented or interfered with solely because modification has been made.

If you convey an object code work under this section in, or with, or specifically for use in, a User Product, and the conveying occurs as part of a transaction in which the right of possession and use of the User Product is transferred to the recipient in perpetuity or for a fixed term (regardless of how the transaction is characterized), the Corresponding Source conveyed under this section must be accompanied by the Installation Information. But this requirement does not apply if neither you nor any third party retains the ability to install modified object code on the User Product (for example, the work has been installed in ROM).

The requirement to provide Installation Information does not include a requirement to continue to provide support service, warranty, or updates for a work that has been modified or installed by the recipient, or for the User Product in which it has been modified or installed. Access to a network may be denied when the modification itself materially and adversely affects the operation of the network or violates the rules and protocols for communication across the network.

Corresponding Source conveyed, and Installation Information provided, in accord with this section must be in a format that is publicly documented (and with an implementation available to the public in source code form), and must require no special password or key for unpacking, reading or copying.

7. Additional Terms.

"Additional permissions" are terms that supplement the terms of this License by making exceptions from one or more of its conditions. Additional permissions that are applicable to the entire Program shall be treated as though they were included in this License, to the extent that they are valid under applicable law. If additional permissions apply only to part of the Program, that part may be used separately under those permissions, but the entire Program remains governed by this License without regard to the additional permissions.

When you convey a copy of a covered work, you may at your option remove any additional permissions from that copy, or from any part of it. (Additional permissions may be written to require their own removal in certain cases when you modify the work.) You may place additional permissions on material, added by you to a covered work, for which you have or can give appropriate copyright permission.

Notwithstanding any other provision of this License, for material you add to a covered work, you may (if authorized by the copyright holders of that material) supplement the terms of this License with terms:

a) Disclaiming warranty or limiting liability differently from the terms of sections 15 and 16 of this License; or

b) Requiring preservation of specified reasonable legal notices or author attributions in that material or in the Appropriate Legal Notices displayed by works containing it; or

c) Prohibiting misrepresentation of the origin of that material, or requiring that modified versions of such material be marked in reasonable ways as different from the original version; or

d) Limiting the use for publicity purposes of names of licensors or authors of the material; or

e) Declining to grant rights under trademark law for use of some trade names, trademarks, or service marks; or

f) Requiring indemnification of licensors and authors of that material by anyone who conveys the material (or modified versions of it) with contractual assumptions of liability to the recipient, for any liability that these contractual assumptions directly impose on those licensors and authors.

All other non-permissive additional terms are considered "further restrictions" within the meaning of section 10\. If the Program as you received it, or any part of it, contains a notice stating that it is governed by this License along with a term that is a further restriction, you may remove that term. If a license document contains a further restriction but permits relicensing or conveying under this License, you may add to a covered work material governed by the terms of that license document, provided that the further restriction does not survive such relicensing or conveying.

If you add terms to a covered work in accord with this section, you must place, in the relevant source files, a statement of the additional terms that apply to those files, or a notice indicating where to find the applicable terms.

Additional terms, permissive or non-permissive, may be stated in the form of a separately written license, or stated as exceptions; the above requirements apply either way.

8. Termination.

You may not propagate or modify a covered work except as expressly provided under this License. Any attempt otherwise to propagate or modify it is void, and will automatically terminate your rights under this License (including any patent licenses granted under the third paragraph of section 11).

However, if you cease all violation of this License, then your license from a particular copyright holder is reinstated (a) provisionally, unless and until the copyright holder explicitly and finally terminates your license, and (b) permanently, if the copyright holder fails to notify you of the violation by some reasonable means prior to 60 days after the cessation.

Moreover, your license from a particular copyright holder is reinstated permanently if the copyright holder notifies you of the violation by some reasonable means, this is the first time you have received notice of violation of this License (for any work) from that copyright holder, and you cure the violation prior to 30 days after your receipt of the notice.

Termination of your rights under this section does not terminate the licenses of parties who have received copies or rights from you under this License. If your rights have been terminated and not permanently reinstated, you do not qualify to receive new licenses for the same material under section 10\.

9. Acceptance Not Required for Having Copies.

You are not required to accept this License in order to receive or run a copy of the Program. Ancillary propagation of a covered work occurring solely as a consequence of using peer-to-peer transmission to receive a copy likewise does not require acceptance. However, nothing other than this License grants you permission to propagate or modify any covered work. These actions infringe copyright if you do not accept this License. Therefore, by modifying or propagating a covered work, you indicate your acceptance of this License to do so.

10. Automatic Licensing of Downstream Recipients.

Each time you convey a covered work, the recipient automatically receives a license from the original licensors, to run, modify and propagate that work, subject to this License. You are not responsible for enforcing compliance by third parties with this License.

An "entity transaction" is a transaction transferring control of an organization, or substantially all assets of one, or subdividing an organization, or merging organizations. If propagation of a covered work results from an entity transaction, each party to that transaction who receives a copy of the work also receives whatever licenses to the work the party's predecessor in interest had or could give under the previous paragraph, plus a right to possession of the Corresponding Source of the work from the predecessor in interest, if the predecessor has it or can get it with reasonable efforts.

You may not impose any further restrictions on the exercise of the rights granted or affirmed under this License. For example, you may not impose a license fee, royalty, or other charge for exercise of rights granted under this License, and you may not initiate litigation (including a cross-claim or counterclaim in a lawsuit) alleging that any patent claim is infringed by making, using, selling, offering for sale, or importing the Program or any portion of it.

11. Patents.

A "contributor" is a copyright holder who authorizes use under this License of the Program or a work on which the Program is based. The work thus licensed is called the contributor's "contributor version".

A contributor's "essential patent claims" are all patent claims owned or controlled by the contributor, whether already acquired or hereafter acquired, that would be infringed by some manner, permitted by this License, of making, using, or selling its contributor version, but do not include claims that would be infringed only as a consequence of further modification of the contributor version. For purposes of this definition, "control" includes the right to grant patent sublicenses in a manner consistent with the requirements of this License.

Each contributor grants you a non-exclusive, worldwide, royalty-free patent license under the contributor's essential patent claims, to make, use, sell, offer for sale, import and otherwise run, modify and propagate the contents of its contributor version.

In the following three paragraphs, a "patent license" is any express agreement or commitment, however denominated, not to enforce a patent (such as an express permission to practice a patent or covenant not to sue for patent infringement). To "grant" such a patent license to a party means to make such an agreement or commitment not to enforce a patent against the party.

If you convey a covered work, knowingly relying on a patent license, and the Corresponding Source of the work is not available for anyone to copy, free of charge and under the terms of this License, through a publicly available network server or other readily accessible means, then you must either (1) cause the Corresponding Source to be so available, or (2) arrange to deprive yourself of the benefit of the patent license for this particular work, or (3) arrange, in a manner consistent with the requirements of this License, to extend the patent license to downstream recipients. "Knowingly relying" means you have actual knowledge that, but for the patent license, your conveying the covered work in a country, or your recipient's use of the covered work in a country, would infringe one or more identifiable patents in that country that you have reason to believe are valid.

If, pursuant to or in connection with a single transaction or arrangement, you convey, or propagate by procuring conveyance of, a covered work, and grant a patent license to some of the parties receiving the covered work authorizing them to use, propagate, modify or convey a specific copy of the covered work, then the patent license you grant is automatically extended to all recipients of the covered work and works based on it.

A patent license is "discriminatory" if it does not include within the scope of its coverage, prohibits the exercise of, or is conditioned on the non-exercise of one or more of the rights that are specifically granted under this License. You may not convey a covered work if you are a party to an arrangement with a third party that is in the business of distributing software, under which you make payment to the third party based on the extent of your activity of conveying the work, and under which the third party grants, to any of the parties who would receive the covered work from you, a discriminatory patent license (a) in connection with copies of the covered work conveyed by you (or copies made from those copies), or (b) primarily for and in connection with specific products or compilations that contain the covered work, unless you entered into that arrangement, or that patent license was granted, prior to 28 March 2007\.

Nothing in this License shall be construed as excluding or limiting any implied license or other defenses to infringement that may otherwise be available to you under applicable patent law.

12. No Surrender of Others' Freedom.

If conditions are imposed on you (whether by court order, agreement or otherwise) that contradict the conditions of this License, they do not excuse you from the conditions of this License. If you cannot convey a covered work so as to satisfy simultaneously your obligations under this License and any other pertinent obligations, then as a consequence you may not convey it at all. For example, if you agree to terms that obligate you to collect a royalty for further conveying from those to whom you convey the Program, the only way you could satisfy both those terms and this License would be to refrain entirely from conveying the Program.

13. Use with the GNU Affero General Public License.

Notwithstanding any other provision of this License, you have permission to link or combine any covered work with a work licensed under version 3 of the GNU Affero General Public License into a single combined work, and to convey the resulting work. The terms of this License will continue to apply to the part which is the covered work, but the special requirements of the GNU Affero General Public License, section 13, concerning interaction through a network will apply to the combination as such.

14. Revised Versions of this License.

The Free Software Foundation may publish revised and/or new versions of the GNU General Public License from time to time. Such new versions will be similar in spirit to the present version, but may differ in detail to address new problems or concerns.

Each version is given a distinguishing version number. If the Program specifies that a certain numbered version of the GNU General Public License "or any later version" applies to it, you have the option of following the terms and conditions either of that numbered version or of any later version published by the Free Software Foundation. If the Program does not specify a version number of the GNU General Public License, you may choose any version ever published by the Free Software Foundation.

If the Program specifies that a proxy can decide which future versions of the GNU General Public License can be used, that proxy's public statement of acceptance of a version permanently authorizes you to choose that version for the Program.

Later license versions may give you additional or different permissions. However, no additional obligations are imposed on any author or copyright holder as a result of your choosing to follow a later version.

15. Disclaimer of Warranty.

THERE IS NO WARRANTY FOR THE PROGRAM, TO THE EXTENT PERMITTED BY APPLICABLE LAW. EXCEPT WHEN OTHERWISE STATED IN WRITING THE COPYRIGHT HOLDERS AND/OR OTHER PARTIES PROVIDE THE PROGRAM "AS IS" WITHOUT WARRANTY OF ANY KIND, EITHER EXPRESSED OR IMPLIED, INCLUDING, BUT NOT LIMITED TO, THE IMPLIED WARRANTIES OF MERCHANTABILITY AND FITNESS FOR A PARTICULAR PURPOSE. THE ENTIRE RISK AS TO THE QUALITY AND PERFORMANCE OF THE PROGRAM IS WITH YOU. SHOULD THE PROGRAM PROVE DEFECTIVE, YOU ASSUME THE COST OF ALL NECESSARY SERVICING, REPAIR OR CORRECTION.

16. Limitation of Liability.

IN NO EVENT UNLESS REQUIRED BY APPLICABLE LAW OR AGREED TO IN WRITING WILL ANY COPYRIGHT HOLDER, OR ANY OTHER PARTY WHO MODIFIES AND/OR CONVEYS THE PROGRAM AS PERMITTED ABOVE, BE LIABLE TO YOU FOR DAMAGES, INCLUDING ANY GENERAL, SPECIAL, INCIDENTAL OR CONSEQUENTIAL DAMAGES ARISING OUT OF THE USE OR INABILITY TO USE THE PROGRAM (INCLUDING BUT NOT LIMITED TO LOSS OF DATA OR DATA BEING RENDERED INACCURATE OR LOSSES SUSTAINED BY YOU OR THIRD PARTIES OR A FAILURE OF THE PROGRAM TO OPERATE WITH ANY OTHER PROGRAMS), EVEN IF SUCH HOLDER OR OTHER PARTY HAS BEEN ADVISED OF THE POSSIBILITY OF SUCH DAMAGES.

17. Interpretation of Sections 15 and 16\.

If the disclaimer of warranty and limitation of liability provided above cannot be given local legal effect according to their terms, reviewing courts shall apply local law that most closely approximates an absolute waiver of all civil liability in connection with the Program, unless a warranty or assumption of liability accompanies a copy of the Program in return for a fee.

END OF TERMS AND CONDITIONS

How to Apply These Terms to Your New Programs

If you develop a new program, and you want it to be of the greatest possible use to the public, the best way to achieve this is to make it free software which everyone can redistribute and change under these terms.

To do so, attach the following notices to the program. It is safest to attach them to the start of each source file to most effectively state the exclusion of warranty; and each file should have at least the "copyright" line and a pointer to where the full notice is found.

\<one line to give the program's name and a brief idea of what it does.\>   
Copyright (C) \<year\>  \<name of author\>

This program is free software: you can redistribute it and/or modify it under the terms of the GNU General Public License as published by the Free Software Foundation, either version 3 of the License, or (at your option) any later version.

This program is distributed in the hope that it will be useful, but WITHOUT ANY WARRANTY; without even the implied warranty of MERCHANTABILITY or FITNESS FOR A PARTICULAR PURPOSE. See the GNU General Public License for more details.

You should have received a copy of the GNU General Public License along with this program. If not, see [https://www.gnu.org/licenses/](https://www.gnu.org/licenses/).

Also add information on how to contact you by electronic and paper mail.

If the program does terminal interaction, make it output a short notice like this when it starts in an interactive mode:

\<program\> Copyright (C) \<year\> \<name of author\>  
This program comes with ABSOLUTELY NO WARRANTY; for details type 'show w'. This is free software, and you are welcome to redistribute it under certain conditions; type 'show c' for details.

The hypothetical commands 'show w' and 'show c' should show the appropriate parts of the General Public License. Of course, your program's commands might be different; for a GUI interface, you would use an "about box".

You should also get your employer (if you work as a programmer) or school, if any, to sign a "copyright disclaimer" for the program, if necessary. For more information on this, and how to apply and follow the GNU GPL, see [https://www.gnu.org/licenses/](https://www.gnu.org/licenses/).

The GNU General Public License does not permit incorporating your program into proprietary programs. If your program is a subroutine library, you may consider it more useful to permit linking proprietary applications with the library. If this is what you want to do, use the GNU Lesser General Public License instead of this License. But first, please read [https://www.gnu.org/licenses/why-not-lgpl.html](https://www.gnu.org/licenses/why-not-lgpl.html).

---

## **MIT-CMU License (HPND)**

The following components are licensed under MIT-CMU License (HPND) reproduced below:

**Pillow 11.3.0**, Copyright © 1997-2011 by Secret Labs AB, Copyright © 1995-2011 by Fredrik Lundh and contributors, Copyright © 2010 by Jeffrey A. Clark and contributors

**License Text:**

By obtaining, using, and/or copying this software and/or its associated documentation, you agree that you have read, understood, and will comply with the following terms and conditions:

Permission to use, copy, modify and distribute this software and its documentation for any purpose and without fee is hereby granted, provided that the above copyright notice appears in all copies, and that both that copyright notice and this permission notice appear in supporting documentation, and that the name of Secret Labs AB or the author not be used in advertising or publicity pertaining to distribution of the software without specific, written prior permission.

SECRET LABS AB AND THE AUTHOR DISCLAIMS ALL WARRANTIES WITH REGARD TO THIS SOFTWARE, INCLUDING ALL IMPLIED WARRANTIES OF MERCHANTABILITY AND FITNESS. IN NO EVENT SHALL SECRET LABS AB OR THE AUTHOR BE LIABLE FOR ANY SPECIAL, INDIRECT OR CONSEQUENTIAL DAMAGES OR ANY DAMAGES WHATSOEVER RESULTING FROM LOSS OF USE, DATA OR PROFITS, WHETHER IN AN ACTION OF CONTRACT, NEGLIGENCE OR OTHER TORTIOUS ACTION, ARISING OUT OF OR IN CONNECTION WITH THE USE OR PERFORMANCE OF THIS SOFTWARE.

---

## **SIL Open Font License v1.1**

The following fonts are licensed under SIL Open Font License v1.1 reproduced below:

**Arsenal SC**, Copyright 2012 The Arsenal Project Authors ([andrij.design@gmail.com](mailto:andrij.design@gmail.com))

**Big Shoulders**, Copyright 2019 The Big Shoulders Project Authors ([https://github.com/xotypeco/big\_shoulders](https://github.com/xotypeco/big_shoulders))

**Boldonse**, Copyright 2024 The Boldonse Project Authors ([https://github.com/googlefonts/boldonse](https://github.com/googlefonts/boldonse))

**Bricolage Grotesque**, Copyright 2022 The Bricolage Grotesque Project Authors ([https://github.com/ateliertriay/bricolage](https://github.com/ateliertriay/bricolage))

**Crimson Pro**, Copyright 2018 The Crimson Pro Project Authors ([https://github.com/Fonthausen/CrimsonPro](https://github.com/Fonthausen/CrimsonPro))

**DM Mono**, Copyright 2020 The DM Mono Project Authors ([https://www.github.com/googlefonts/dm-mono](https://www.github.com/googlefonts/dm-mono))

**Erica One**, Copyright (c) 2011 by LatinoType Limitada ([luciano@latinotype.com](mailto:luciano@latinotype.com)), with Reserved Font Name "Erica One"

**Geist Mono**, Copyright 2024 The Geist Project Authors ([https://github.com/vercel/geist-font.git](https://github.com/vercel/geist-font.git))

**Gloock**, Copyright 2022 The Gloock Project Authors ([https://github.com/duartp/gloock](https://github.com/duartp/gloock))

**IBM Plex Mono**, Copyright © 2017 IBM Corp., with Reserved Font Name "Plex"

**Instrument Sans**, Copyright 2022 The Instrument Sans Project Authors ([https://github.com/Instrument/instrument-sans](https://github.com/Instrument/instrument-sans))

**Italiana**, Copyright (c) 2011, Santiago Orozco ([hi@typemade.mx](mailto:hi@typemade.mx)), with Reserved Font Name "Italiana"

**JetBrains Mono**, Copyright 2020 The JetBrains Mono Project Authors ([https://github.com/JetBrains/JetBrainsMono](https://github.com/JetBrains/JetBrainsMono))

**Jura**, Copyright 2019 The Jura Project Authors ([https://github.com/ossobuffo/jura](https://github.com/ossobuffo/jura))

**Libre Baskerville**, Copyright 2012 The Libre Baskerville Project Authors ([https://github.com/impallari/Libre-Baskerville](https://github.com/impallari/Libre-Baskerville)), with Reserved Font Name "Libre Baskerville"

**Lora**, Copyright 2011 The Lora Project Authors ([https://github.com/cyrealtype/Lora-Cyrillic](https://github.com/cyrealtype/Lora-Cyrillic)), with Reserved Font Name "Lora"

**National Park**, Copyright 2025 The National Park Project Authors ([https://github.com/benhoepner/National-Park](https://github.com/benhoepner/National-Park))

**Nothing You Could Do**, Copyright (c) 2010, Kimberly Geswein (kimberlygeswein.com)

**Outfit**, Copyright 2021 The Outfit Project Authors ([https://github.com/Outfitio/Outfit-Fonts](https://github.com/Outfitio/Outfit-Fonts))

**Pixelify Sans**, Copyright 2021 The Pixelify Sans Project Authors ([https://github.com/eifetx/Pixelify-Sans](https://github.com/eifetx/Pixelify-Sans))

**Poiret One**, Copyright (c) 2011, Denis Masharov ([denis.masharov@gmail.com](mailto:denis.masharov@gmail.com))

**Red Hat Mono**, Copyright 2024 The Red Hat Project Authors ([https://github.com/RedHatOfficial/RedHatFont](https://github.com/RedHatOfficial/RedHatFont))

**Silkscreen**, Copyright 2001 The Silkscreen Project Authors ([https://github.com/googlefonts/silkscreen](https://github.com/googlefonts/silkscreen))

**Smooch Sans**, Copyright 2016 The Smooch Sans Project Authors ([https://github.com/googlefonts/smooch-sans](https://github.com/googlefonts/smooch-sans))

**Tektur**, Copyright 2023 The Tektur Project Authors ([https://www.github.com/hyvyys/Tektur](https://www.github.com/hyvyys/Tektur))

**Work Sans**, Copyright 2019 The Work Sans Project Authors ([https://github.com/weiweihuanghuang/Work-Sans](https://github.com/weiweihuanghuang/Work-Sans))

**Young Serif**, Copyright 2023 The Young Serif Project Authors ([https://github.com/noirblancrouge/YoungSerif](https://github.com/noirblancrouge/YoungSerif))

**License Text:**

---

## **SIL OPEN FONT LICENSE Version 1.1 \- 26 February 2007**

PREAMBLE

The goals of the Open Font License (OFL) are to stimulate worldwide development of collaborative font projects, to support the font creation efforts of academic and linguistic communities, and to provide a free and open framework in which fonts may be shared and improved in partnership with others.

The OFL allows the licensed fonts to be used, studied, modified and redistributed freely as long as they are not sold by themselves. The fonts, including any derivative works, can be bundled, embedded, redistributed and/or sold with any software provided that any reserved names are not used by derivative works. The fonts and derivatives, however, cannot be released under any other type of license. The requirement for fonts to remain under this license does not apply to any document created using the fonts or their derivatives.

DEFINITIONS

"Font Software" refers to the set of files released by the Copyright Holder(s) under this license and clearly marked as such. This may include source files, build scripts and documentation.

"Reserved Font Name" refers to any names specified as such after the copyright statement(s).

"Original Version" refers to the collection of Font Software components as distributed by the Copyright Holder(s).

"Modified Version" refers to any derivative made by adding to, deleting, or substituting \-- in part or in whole \-- any of the components of the Original Version, by changing formats or by porting the Font Software to a new environment.

"Author" refers to any designer, engineer, programmer, technical writer or other person who contributed to the Font Software.

PERMISSION & CONDITIONS

Permission is hereby granted, free of charge, to any person obtaining a copy of the Font Software, to use, study, copy, merge, embed, modify, redistribute, and sell modified and unmodified copies of the Font Software, subject to the following conditions:

1) Neither the Font Software nor any of its individual components, in Original or Modified Versions, may be sold by itself.  
     
2) Original or Modified Versions of the Font Software may be bundled, redistributed and/or sold with any software, provided that each copy contains the above copyright notice and this license. These can be included either as stand-alone text files, human-readable headers or in the appropriate machine-readable metadata fields within text or binary files as long as those fields can be easily viewed by the user.  
     
3) No Modified Version of the Font Software may use the Reserved Font Name(s) unless explicit written permission is granted by the corresponding Copyright Holder. This restriction only applies to the primary font name as presented to the users.  
     
4) The name(s) of the Copyright Holder(s) or the Author(s) of the Font Software shall not be used to promote, endorse or advertise any Modified Version, except to acknowledge the contribution(s) of the Copyright Holder(s) and the Author(s) or with their explicit written permission.  
     
5) The Font Software, modified or unmodified, in part or in whole, must be distributed entirely under this license, and must not be distributed under any other license. The requirement for fonts to remain under this license does not apply to any document created using the Font Software.

TERMINATION

This license becomes null and void if any of the above conditions are not met.

DISCLAIMER

THE FONT SOFTWARE IS PROVIDED "AS IS", WITHOUT WARRANTY OF ANY KIND, EXPRESS OR IMPLIED, INCLUDING BUT NOT LIMITED TO ANY WARRANTIES OF MERCHANTABILITY, FITNESS FOR A PARTICULAR PURPOSE AND NONINFRINGEMENT OF COPYRIGHT, PATENT, TRADEMARK, OR OTHER RIGHT. IN NO EVENT SHALL THE COPYRIGHT HOLDER BE LIABLE FOR ANY CLAIM, DAMAGES OR OTHER LIABILITY, INCLUDING ANY GENERAL, SPECIAL, INDIRECT, INCIDENTAL, OR CONSEQUENTIAL DAMAGES, WHETHER IN AN ACTION OF CONTRACT, TORT OR OTHERWISE, ARISING FROM, OUT OF THE USE OR INABILITY TO USE THE FONT SOFTWARE OR FROM OTHER DEALINGS IN THE FONT SOFTWARE.  